Loading
Loading

Resources in MCP allow your server to expose information that can be directly included in prompts, rather than requiring tool calls to access data. This creates a more efficient way to provide context to AI models.

Sequence diagram of resource access: a user types "What's in the @..." in the CLI, our code sends a ReadResourceRequest to the MCP server, and the server returns a ReadResourceResult containing the resource content

The diagram above shows how resources work: when a user types something like "What's in the @..." our code recognizes this as a resource request, sends a ReadResourceRequest to the MCP server, and gets back a ReadResourceResult with the actual content.

Implementing Resource Reading

To enable resource access in your MCP client, you need to implement a read_resource function. First, add the necessary imports:

python
import json
from pydantic import AnyUrl

The core function makes a request to the MCP server and processes the response based on its MIME type:

python
async def read_resource(self, uri: str) -> Any:
    result = await self.session().read_resource(AnyUrl(uri))
    resource = result.contents[0]

    if isinstance(resource, types.TextResourceContents):
        if resource.mimeType == "application/json":
            return json.loads(resource.text)

    return resource.text

Understanding the Response Structure

When you request a resource, the server returns a result with a contents list. We access the first element since we typically only need one resource at a time. The response includes:

  • The actual content (text or data)
  • A MIME type that tells us how to parse the content
  • Other metadata about the resource

Content Type Handling

The function checks the MIME type to determine how to process the content:

  • If it's application/json, parse the text as JSON and return the parsed object
  • Otherwise, return the raw text content

This approach handles both structured data (like JSON) and plain text documents seamlessly.

Testing Resource Access

Once implemented, you can test the resource functionality through your CLI application. When you type "@" followed by a resource name, the system will:

  1. Show available resources in an autocomplete list
  2. Let you select a resource using arrow keys and space
  3. Include the resource content directly in your prompt
  4. Send everything to the AI model without requiring additional tool calls

This creates a much smoother user experience compared to having the AI model make separate tool calls to access document contents. The resource content becomes part of the initial context, allowing for immediate responses about the data.