Prompts in MCP servers let you define pre-built, high-quality instructions that clients can use instead of writing their own prompts from scratch. Think of them as carefully crafted templates that give better results than what users might come up with on their own.

Why Use Prompts?
Here's the key insight: users can already ask Claude to do most tasks directly. For example, a user could type "reformat the report.pdf in markdown" and get decent results. But they'll get much better results if you provide a thoroughly tested, specialized prompt that handles edge cases and follows best practices.
As the MCP server author, you can spend time crafting, testing, and evaluating prompts that work consistently across different scenarios. Users benefit from this expertise without having to become prompt engineering experts themselves.

Building a Format Command
Let's implement a practical example: a format command that converts documents to markdown. Users will type /format doc_id and get back a professionally formatted markdown version of their document.
The workflow looks like this:
- User types
/to see available commands - They select
formatand specify a document ID - Claude uses your pre-built prompt to read and reformat the document
- The result is clean markdown with proper headers, lists, and formatting
Defining Prompts
Prompts use a similar decorator pattern to tools and resources:
from mcp.server.fastmcp.prompts import base
@mcp.prompt(
name="format",
description="Rewrites the contents of the document in Markdown format."
)
def format_document(
doc_id: str = Field(description="Id of the document to format")
) -> list[base.Message]:
prompt = f"""
Your goal is to reformat a document to be written with markdown syntax.
The id of the document you need to reformat is:
<document_id>
{doc_id}
</document_id>
Add in headers, bullet points, tables, etc as necessary. Feel free to add in structure.
Use the 'edit_document' tool to edit the document. After the document has been reformatted...
"""
return [
base.UserMessage(prompt)
]The function returns a list of messages that get sent directly to Claude. You can include multiple user and assistant messages to create more complex conversation flows.
Testing Your Prompts
Use the MCP Inspector to test your prompts before deploying them:

The inspector shows you exactly what messages will be sent to Claude, including how variables get interpolated into your prompt template. This lets you verify the prompt looks correct before users start relying on it.
Key Benefits
- Consistency - Users get reliable results every time
- Expertise - You can encode domain knowledge into prompts
- Reusability - Multiple client applications can use the same prompts
- Maintenance - Update prompts in one place to improve all clients
Prompts work best when they're specialized for your MCP server's domain. A document management server might have prompts for formatting, summarizing, or analyzing documents. A data analysis server might have prompts for generating reports or visualizations.
The goal is to provide prompts that are so well-crafted and tested that users prefer them over writing their own instructions from scratch.