Loading
Loading

Now that we have our MCP server working, it's time to build the client side. The client is what allows our application code to communicate with the MCP server and access its functionality.

Understanding the Client Architecture

In most real-world projects, you'll either implement an MCP client or an MCP server - not both. We're building both in this project just so you can see how they work together.

Diagram noting that a project normally implements either an MCP client or an MCP server; our project implements both, showing the MCP client inside our server connected to the MCP server

The MCP client consists of two main components:

  • MCP Client - A custom class we create to make using the session easier
  • Client Session - The actual connection to the server (part of the MCP Python SDK)

Diagram of mcp_client.py containing the MCP Client, a custom class we author to make using the session easier, and the Client Session, the actual connection to the MCP server

The client session requires careful resource management - we need to properly clean up connections when we're done. That's why we wrap it in our own class that handles all the cleanup automatically.

How the Client Fits Into Our Application

Remember our application flow diagram? The client is what enables our code to interact with the MCP server at two key points:

Sequence diagram of the application flow with callouts highlighting where our CLI code uses the client to get a list of tools to pass to Claude and where it uses the client to call a tool

Our CLI code uses the client to:

  • Get a list of available tools to send to Claude
  • Execute tools when Claude requests them

Implementing Core Client Functions

We need to implement two essential functions: list_tools() and call_tool().

List Tools Function

This function gets all available tools from the MCP server:

python
async def list_tools(self) -> list[types.Tool]:
    result = await self.session().list_tools()
    return result.tools

It's straightforward - we access our session (the connection to the server), call the built-in list_tools() method, and return the tools from the result.

Call Tool Function

This function executes a specific tool on the server:

python
async def call_tool(
    self, tool_name: str, tool_input: dict
) -> types.CallToolResult | None:
    return await self.session().call_tool(tool_name, tool_input)

We pass the tool name and input parameters (provided by Claude) to the server and return the result.

Testing the Client

The client file includes a simple test harness at the bottom. Have it call one of your new methods and print the result:

python
async with MCPClient(
    command="uv", args=["run", "mcp_server.py"]
) as client:
    result = await client.list_tools()
    print(result)

Then run the file directly to verify everything works:

uv run mcp_client.py

This will connect to your MCP server and print out the available tools. You should see output showing your tool definitions, including descriptions and input schemas.

Putting It All Together

Once the client functions are implemented, you can test the complete flow by running your main application:

uv run main.py

Try asking:

What is the contents of the report.pdf document?

Here's what happens behind the scenes:

  1. Your application uses the client to get available tools
  2. These tools are sent to Claude along with your question
  3. Claude decides to use the read_doc_contents tool
  4. Your application uses the client to execute that tool
  5. The result is returned to Claude, who then responds to you

The client acts as the bridge between your application logic and the MCP server's functionality, making it easy to integrate powerful tools into your AI workflows.