Loading
Loading

Model Context Protocol (MCP) is a communication layer that provides Claude with context and tools without requiring you to write a bunch of tedious integration code. Think of it as a way to shift the burden of tool definitions and execution away from your server to specialized MCP servers.

Our server's MCP Client connects to two MCP Servers that each hold tools, prompts and resources and call an outside service.

When you first encounter MCP, you'll see diagrams showing the basic architecture: an MCP Client (your server) connecting to MCP Servers that contain tools, prompts, and resources. Each MCP Server acts as an interface to some outside service.

The Problem MCP Solves

Let's say you're building a chat interface where users can ask Claude about their GitHub data. A user might ask "What open pull requests are there across all my repositories?" To handle this, Claude needs tools to access GitHub's API.

Mockup of the sample chat app: the user question quoted above, an AI reply showing three dots, and a Send button.

GitHub has massive functionality - repositories, pull requests, issues, projects, and tons more. Without MCP, you'd need to create an incredible number of tool schemas and functions to handle all of GitHub's features.

Our server holding eight GitHub tools such as get_repos and search_issues, each with its own schema and function.

This means writing, testing, and maintaining all that integration code yourself. That's a lot of effort and ongoing maintenance burden.

How MCP Works

MCP shifts this burden by moving tool definitions and execution from your server to dedicated MCP servers. Instead of you authoring all those GitHub tools, an MCP Server for GitHub handles it.

Our server holds the get_repos tool with its "schema" and "fn", and exchanges messages with an empty MCP Server and Claude.

The MCP Server wraps up tons of functionality around GitHub and exposes it as a standardized set of tools. Your application connects to this MCP server instead of implementing everything from scratch.

MCP Servers Explained

MCP Servers provide access to data or functionality implemented by outside services. They act as specialized interfaces that expose tools, prompts, and resources in a standardized way.

Our server talks both ways with Claude and a GitHub MCP server whose get_repos tool, a schema and a function, calls GitHub.

In our GitHub example, the MCP Server for GitHub contains tools like get_repos() and connects directly to GitHub's API. Your server communicates with the MCP server, which handles all the GitHub-specific implementation details.

Common Questions

Who authors MCP Servers?

Anyone can create an MCP server implementation. Often, service providers themselves will make their own official MCP implementations. For example, AWS might release an official MCP server with tools for their various services.

How is this different from calling APIs directly?

MCP servers provide tool schemas and functions already defined for you. If you want to call an API directly, you'll be authoring those tool definitions on your own. MCP saves you that implementation work.

Isn't MCP just the same as tool use?

This is a common misconception. MCP servers and tool use are complementary but different concepts. MCP servers provide tool schemas and functions already defined for you, while tool use is about how Claude actually calls those tools. The key difference is who does the work - with MCP, someone else has already implemented the tools for you.

The benefit is clear: instead of maintaining a complex set of integrations yourself, you can leverage MCP servers that handle the heavy lifting of connecting to external services.