Now that we've built our MCP server, let's review the three core server primitives and understand when to use each one. The key insight is that each primitive is controlled by a different part of your application stack.
Tools: Model-Controlled
Tools are controlled entirely by Claude. The AI model decides when to call these functions, and the results are used directly by Claude to accomplish tasks.
Tools are perfect for giving Claude additional capabilities it can use autonomously. When you ask Claude to "calculate the square root of 3 using JavaScript," it's Claude that decides to use a JavaScript execution tool to run the calculation.
Resources: App-Controlled
Resources are controlled by your application code. Your app decides when to fetch resource data and how to use it - typically for UI elements or to add context to conversations.
In our project, we used resources in two ways:
- Fetching data to populate autocomplete options in the UI
- Retrieving content to augment prompts with additional context
Think of the "Add from Google Drive" feature in Claude's interface - the application code determines which documents to show and handles injecting their content into the chat context.
Prompts: User-Controlled
Prompts are triggered by user actions. Users decide when to run these predefined workflows through UI interactions like button clicks, menu selections, or slash commands.
Prompts are ideal for implementing workflows that users can trigger on demand. In Claude's interface, those workflow buttons below the chat input are examples of prompts - predefined, optimized workflows that users can start with a single click.
Choosing the Right Primitive
Here's a quick decision guide:
- Need to give Claude new capabilities? Use tools
- Need to get data into your app for UI or context? Use resources
- Want to create predefined workflows for users? Use prompts
You can see all three primitives in action in Claude's official interface. The workflow buttons demonstrate prompts, the Google Drive integration shows resources in action, and when Claude executes code or performs calculations, it's using tools behind the scenes.
These are high-level guidelines to help you choose the right primitive for your specific use case. Each serves a different part of your application stack - tools serve the model, resources serve your app, and prompts serve your users.