Loading
Loading

The final step in building our MCP client is implementing prompt functionality. This allows us to list all available prompts from the server and retrieve specific prompts with variables filled in.

Implementing List Prompts

The list_prompts method is straightforward. It calls the session's list prompts function and returns the prompts:

python
async def list_prompts(self) -> list[types.Prompt]:
    result = await self.session().list_prompts()
    return result.prompts

Getting Individual Prompts

The get_prompt method is more interesting because it handles variable interpolation. When you request a prompt, you provide arguments that get passed to the prompt function as keyword arguments:

python
async def get_prompt(self, prompt_name, args: dict[str, str]):
    result = await self.session().get_prompt(prompt_name, args)
    return result.messages

For example, if your server has a format_document prompt that expects a doc_id parameter, the arguments dictionary would contain {"doc_id": "plan.md"}. This value gets interpolated into the prompt template.

Testing Prompts in Action

Once implemented, you can test prompts through the CLI. When you type a slash (/), available prompts appear as commands. Selecting a prompt like "format" will prompt you to choose from available documents.

The CLI after typing "/format plan.md", showing a dropdown of available documents — deposition.md, report.pdf, financials.docx, outlook.pdf, plan.md, and spec.txt — with plan.md highlighted

After selecting a document, the system sends the complete prompt to Claude. The AI receives both the formatting instructions and the document ID, then uses available tools to fetch and process the content.

How Prompts Work

Slide explaining prompts: they define a set of user and assistant messages clients can use and should be high quality, well-tested, and relevant to the MCP's purpose — alongside an MCP server code snippet defining a "format" prompt with the @mcp.prompt decorator

Prompts define a set of user and assistant messages that clients can use. They should be high-quality, well-tested, and relevant to your MCP server's purpose. The workflow is:

  • Write and evaluate a prompt relevant to your server's functionality
  • Define the prompt in your MCP server using the @mcp.prompt decorator
  • Clients can request the prompt at any time
  • Arguments provided by the client become keyword arguments in your prompt function
  • The function returns formatted messages ready for the AI model

This system creates reusable, parameterized prompts that maintain consistency while allowing customization through variables. It's particularly useful for complex workflows where you want to ensure the AI receives properly structured instructions every time.